# Backends: mapping your systems

`StorefrontBackend` and `MerchantBackend` translate your systems into the records the
agents read. This guide covers identity and credentials, ordered flows, checkout, products
with options, and missing figures. The method docstrings in each role's `backend.py` and
`types.py` are the contract. The retail and telecom examples show all of it running.

## Step 1: Decide who the caller is and how you authenticate

**Bind identity at session start.** Your host authenticates the caller and starts a session
with the principal it resolved: a customer id for the shopping agent, a merchant id and an
operator for the merchant agent. Every backend method receives that session object and
reads the identity from it. No route and no tool argument ever carries a user id.

**Keep the credential beside the identity.** Whatever your backend needs to call your
platform for that principal lives with the session, never with the model:

- A per-customer token: put it on a subclass of the session context, or in a store your host
  fills at sign-in and the backend reads by customer id.
- A service credential: pass it to the backend's constructor.

**Treat a guest as a principal.** Mark the session as a guest. When a read needs an account
(order history, saved addresses), raise an exception your executor subclass turns into "ask
the customer to sign in". When the guest signs in, start a new session. The example hosts
take a demo profile id at session start as a stand-in for real sign-in.

**On Managed Agents,** the platform holds one credential per MCP server in a vault, and your
MCP server derives the customer from the authenticated request. Carry a per-customer
identity as one vault credential per customer session, or as a signed claim your gateway
verifies on each request.

## Step 2: Keep multi-step flows in order

Some flows only make sense in sequence: verify identity, then check eligibility, then
submit; hold seats, then confirm. The backend enforces that order.

1. Keep the flow's state in the backend, keyed by session.
2. When a call arrives before the step it depends on, raise your own exception class.
3. Map that class in an executor subclass (`domain_error`) so the tool result names the
   missing step instead of reading as a system failure. The model then tells the customer
   what comes first.
4. For a write your platform deduplicates, derive an idempotency key from the session id
   and a hash of the cart lines.
5. When the customer completes a step outside the conversation (a payment page, a
   verification code), have the host queue an app event on the session; the next turn reads
   it.

The entertainment example's ticketing engine enforces hold limits, expiry, and ownership
this way, and its executor subclass relays the engine's messages to the model.

## Step 3: Decide how checkout completes

The `checkout` tool ends the agent's part: it renders the cart. Nothing in this repo places
an order or takes payment. Pick one of three handoffs for the checkout card:

| Your situation | What the card does | What you implement |
|---|---|---|
| Checkout is a route in your own app | Links to that route | Nothing; the default applies |
| Platform hosted checkout (the cart API cannot take payment server-side) | Opens the platform's hosted checkout URL | `checkout_handoff` returns the URL for this cart |
| Marketplace where each seller checks out separately | Shows one link per seller | `checkout_handoff` returns one entry per seller |

The executor adds what `checkout_handoff` returns to the card's payload after the model's
call, so the URL never passes through the model. The example cards link only `https` URLs. When payment completes, queue an app event
so the next turn knows.

## Step 4: Map products with options

A product or listing record is one of three shapes:

| Shape | How to recognize it | What the agents do with it |
|---|---|---|
| Plain | No options | Search returns it; the cart, price updates, and restocks take its id |
| Family | Has `options`, e.g. size: twin, queen, king | Search returns it; details list its variants. Cart, price, and restock writes need a variant id; pause, promotion, and content edits may name the family |
| Variant | Has `option_values` (one value per option) and `variant_of` (the family's id) | Returned inside its family's details with its own id, price, and stock; the cart, price updates, and restocks take its id |

A variant's id goes wherever a product or listing id goes; there is no separate variant-id
field. Family and variant ids share one namespace, so if a parent's platform id can equal a
child's, prefix the family id in your backend. Search matches option values as well as
attributes, so a filter like size = king works. A backend that has already resolved every
option from the query may return the variant from search; otherwise search returns
families.

**Mapping from common catalog models.**

| Your catalog | Family | Variant | Plain |
|---|---|---|---|
| Parent and child records; the parent is not purchasable | The parent: its id, content, and variation attributes as options | Each child: id, price, stock, option values, parent id | A standalone product |
| Every row is a purchasable SKU; siblings share a group key (a shopping feed) | Synthesized: a prefixed group key as the id, the first row's title and image, options collected from the rows; details resolve that id | Each row, with the synthesized id as its family | A row with no group |
| A product shell that always has variants; price and stock only on variants | The product: id, content, option names and values | Each variant | A one-variant product, served under the variant's id with no options |

```text
your platform                              this record
product  P-88  "Trail Tee"                 {"product_id": "P-88", "title": "Trail Tee", "price": 24.0,
  option  size: S M L                       "options": {"size": ["S", "M", "L"]}}
  variant V-1  S  24.00  12 in stock       details.variants[0] = {"product_id": "V-1", "price": 24.0,
  variant V-2  M  24.00   0 in stock         "in_stock": true, "option_values": {"size": "S"},
  variant V-3  L  26.00   4 in stock         "variant_of": "P-88"}  … and V-2, V-3
```

**What is not a variant.**

- A price or availability computed per request (a nightly rate for searched dates, a fare
  for a party size, a seat). The request's dimensions arrive as search filters and the
  record returned is a quote for that context. The travel example prices its stays this way. A
  booking engine whose room types are stocked and priced apart may still list them as
  variants of a property.
- Siblings that differ in more than their option values (ticket tiers with their own
  sections and fees; plan tiers with their own allowances). Keep them as separate records
  grouped by an attribute, as the entertainment example does.
- One product sold by several sellers at different prices. A record has one price: return
  the offer you would sell, or list each offer as its own record.
- Built-to-order products, bundles, and menu items with modifiers. The choices travel as
  request attributes or in your own cart extension, and the backend prices them.
- Goods priced by measured weight. Quantity counts whole units, so sell them as fixed packs,
  which may themselves be variants.

**A family's own figures.**

- Storefront price is the lowest in-stock variant's (a "from" price); a family is in stock
  while any variant is.
- Portal price is the lowest variant's, in stock or not, so the catalog does not show a move
  when a size sells out; stock is the sum. The portal reads the per-variant range from the
  pricing context.
- Title, description, and image describe the family. A variant may override any field it
  inherits (a color with its own image). Inside the family's details each variant is a
  compact row: id, option values, price, stock, and only the fields that differ.
- Only the variants listed exist. If the king/blush row is absent, the product is not sold in
  king/blush; the agent says so and offers the nearest listed variant.

**How many variants.** Details return every variant of a family inside one fenced result,
capped at `max_fenced_chars` (12,000 characters by default). A compact row is 70 to 120
characters, so a family holds up to about sixty variants. Serve a larger matrix as one
family per leading option: a shoe in eight colors and fourteen sizes becomes eight families
of fourteen. Past the cap the result is cut short with no error, so check your largest
family against it.

**Out of stock.** When `add_to_cart` names a variant that exists but cannot be bought, raise
`Unavailable` with a message of ids only: what is out, and which sibling variants are in
stock. The executor relays it and nothing is written. The retail, travel, and telecom examples
do this. Use `NotOffered` and the `enable_*` switches for things the store does not sell at all.

## Step 5: Apply merchant writes to families

| Write | Names | On the family id |
|---|---|---|
| Price update | A variant | Held by the executor, which points at the variant ids; "all sizes up 5%" is one item per variant |
| Restock | A variant | Held the same way |
| Pause or activate | Either | Takes every variant off sale or back on |
| Promotion | Either | Expands to one line per variant, each with its own before and after; each counts toward the items-per-change limit |
| Content edit | Either | Edits shared content; a backend whose variants share the family's content fields refuses those fields on a variant, as the retail example does |

If your domain's price field has another name (a nightly rate, a fare), add that name to
`price_bearing_fields` on the merchant config, or the price cap is not checked.

A price update below the floor is refused; a promotion that takes an item below its floor is
staged with a note naming the item and the floor, since a clearance below cost is a decision
the operator may make knowingly. Pass each target's `PricingContext` as `pricing=` when
staging so the ledger can write that note. At apply, pass the ledger a `live_value` lookup that
returns an item's current value, so a change staged against a value that has since moved is
refused at apply, with a note to re-stage it from the current value.

## Step 6: Return `None` for figures your platform cannot supply

Never return a stand-in zero. Return `None` and say why in a short note.

| Where | What to return |
|---|---|
| Business snapshot | `None` for traffic, conversion rate, or average order value it lacks; the note says which |
| Metric series | An empty series with a note saying why |
| Campaign | `None` for spend or revenue the channel does not report |
| Pricing context | `min_price_basis`: whether the floor is the item's cost or a store rule |
| Inventory alerts, order issues | Alerts and issues derived from stock and orders when the platform has no such object; only the kinds you can compute |
| Merchant context | A `limitations` list (source and one clause each) for store-wide gaps, such as a short order history |

The retail merchant example returns two limitations: a 90-day order history and an email
channel that reports no revenue.

## Where to see it in the examples

- Retail catalog: a mattress by size (one size out of stock, prices that step), a pillowcase
  set by size and color (one combination out of stock), a tinted moisturizer in six shades
  at one price, and a weighted blanket whose description states the rule for choosing a
  weight.
- Telecom catalog: a phone by storage and color, with an installment per variant.
- The fixtures list each variant compactly under its family; the shared loader fills in the rest
  and derives the options. The wire shape is what the details tool returns.
- Retail and telecom `merchant_inventory.json` hold the matching variant rows; the retail
  merchant context shows `limitations`; the entertainment example shows a fixed-order flow.
